# Working in this repository

Context for contributors on how this SDK is put together, plus the things reviews most often come back to. Setup instructions live in [CONTRIBUTING.md](CONTRIBUTING.md).

## Overview

- The official Ruby SDK for the Claude API (the `anthropic` gem). Much of it is produced via code generation from the OpenAPI spec, with hand-written helpers (`lib/anthropic/helpers/**`: streaming, tools, input schemas, platform clients), credentials, middleware and examples layered on top.
- Generated files are safe to edit. New generator output is git-merged with custom changes rather than overwriting them, so fix things where they live; a collision is just a merge conflict.
- Fix things upstream first wherever you can, before reaching for custom code: a missing parameter, an out-of-date doc string, or a response the models can't represent (a missing required field, an unknown enum member, a nullability mismatch) belongs in the OpenAPI spec, and broken generated infrastructure (`lib/anthropic/internal/**`: transport, retries, SSE and multipart handling, coercion) belongs in the generator — fixing it there is preferred over a local patch.
- PRs target the default branch (`main` on the public repo). `next` belongs to release automation — don't open PRs against it or push to it; a commit that lands there outside the release flow breaks the sync. Rebase onto the current default branch before asking for review — a stale base shows up as unrelated "changed" files.
- `lib/anthropic/version.rb`, `.release-please-manifest.json`, the gem's own entry in `Gemfile.lock`, the `README.md` version block and `CHANGELOG.md` are written by release automation.

## Build, test, lint

- `./scripts/bootstrap` installs the bundle; `./scripts/test` starts the mock API server (`./scripts/mock`, needs Node) and runs the suite; run `./scripts/lint` before pushing (it is exactly what CI runs) and format only the files you touched, e.g. `bundle exec rubocop -a <files>` — a whole-tree `./scripts/format` also reflows long lines and restyles `rbi/`/`sig/` files you never opened, since CI doesn't check formatting. A single file runs with `bundle exec rake test TEST=test/anthropic/…_test.rb`.
- Lint is rubocop plus `steep check` (RBS) plus Sorbet, and the Sorbet step is `srb typecheck --dir examples` — the examples are type-checked in CI on top of `rbi/`. A bare `bundle exec srb tc` never looks at `examples/`, which is how "green locally, red in CI" has happened; use the `--dir examples` form after touching examples or any signature they use. Rubocop runs with `Layout/LineLength` excluded, so line length is never what fails CI; trailing whitespace (easy to pick up while resolving a sync conflict) and missing parentheses are.
- Only the generated `ResourceTest` suites under `test/anthropic/resources/**` need the mock server (port 4010, or `TEST_API_BASE_URL`); `APIConnectionError`s there mean the mock isn't running. Everything else runs offline against WebMock — helper, credentials, middleware and client tests, plus the hand-written `resources/messages/streaming_test.rb` and `resources/beta/messages/streaming_test.rb` that sit inside that directory. Live tests against real cloud providers only run with `ANTHROPIC_LIVE=1`, and the Bedrock/AWS unit tests read ambient AWS state (`AWS_*` variables and `~/.aws` profiles), so if they fail locally on region, profile or credential lookup, run them with `AWS_*` unset and `AWS_CONFIG_FILE=/dev/null AWS_SHARED_CREDENTIALS_FILE=/dev/null`.
- CI's `./scripts/detect-breaking-changes` restores the release base's generated tests and `client_test.rb` and re-runs `./scripts/lint` over them, but nothing in lint type-checks `test/`, so it will not notice a removed or renamed method or keyword — treat public-surface removals as a review item: deprecate first (a forwarding alias plus `warn(…, category: :deprecated)`) and remove later, in step with the other SDKs.
- The gem supports Ruby 3.2+, and users also run it on Ruby 4 (Prism) and JRuby, which CI doesn't cover; both have broken on load-time edge cases before (bytecode precompilation of unusual syntax, constant resolution during `require`), so keep load-time code boring and take reports from those runtimes seriously.
- Examples are executable scripts (`#!/usr/bin/env ruby`, `# frozen_string_literal: true`, a `# typed:` sigil, `require_relative "../lib/anthropic"`), linted and type-checked with everything else. Match the sigil of neighbouring examples of the same kind: client and streaming examples are `typed: strong`, the tool runner examples are `typed: true`, and the other `BaseModel`/`BaseTool` DSL examples (tools, structured output, input schemas) can't type-check today and stay `typed: false` or unsigilled, where Sorbet checks little beyond syntax and constant names. New user-facing helpers usually come with an example and a `helpers.md` section, using a current public model id like the neighbouring examples; user documentation beyond `helpers.md` lives outside this repo (see CONTRIBUTING.md), so say in the PR what needs documenting.

## Types and signatures

- Generated code exists three times: Ruby with YARD docs in `lib/`, Sorbet in `rbi/`, RBS in `sig/`. Solargraph reads the YARD, Sorbet/Tapioca the `.rbi`, Steep and ruby-lsp the `.rbs`, and no tool compares either signature set with `lib/` (`steep check` validates `sig/` on its own; Sorbet reads `rbi/` and `examples/`), so agreement is kept by review — which regularly catches a keyword present in `lib/` but missing from a signature, or a documented block signature that doesn't match what the code yields. `.rbi` files repeat the YARD prose; `.rbs` files carry none. Not every hand-written helper has all three yet: update whichever surfaces exist for the thing you touch, and give new public helpers all three.
- Sorbet has no literal types, so API enums are branded `Symbol` aliases with constants (`Anthropic::StopReason::TOOL_USE`, `Anthropic::Models::AnthropicBeta::*`). In Sorbet-checked files — the typed examples — `message.stop_reason == :tool_use` is an error (an always-false comparison) and Sorbet never narrows through `case … in`, which it rejects outright as an untyped branch under `typed: strong`; narrow with `case … when Klass`, `content.grep(Anthropic::Models::ToolUseBlock)` or `is_a?`, or compare against the constants.
- Public value objects are plain classes with explicit readers declared in all three surfaces (`Anthropic::APIRequest`/`APIResponse`) rather than `Data.define`/`Struct`, whose synthesized members LSPs and both checkers can't see.
- Sorbet upgrades have turned previously valid `.rbi` output into errors for downstream Tapioca users before; if the lockfile's `sorbet` moves, run the full `rake typecheck` and fix `rbi/` in the same PR.

## Code organization

- `Anthropic::Helpers::*` holds the hand-written features, and the short public names are alias shims at the top of `lib/anthropic/` (`streaming.rb` → `Anthropic::Streaming`, `bedrock.rb` → `Anthropic::BedrockClient`, `vertex.rb`, `aws.rb`, `bedrock_mantle.rb`, `google_cloud.rb`, `foundry.rb`, `input_schema.rb`, `mcp.rb`). A new public helper gets a shim, its rbi/rbs, and a `helpers.md` mention.
- `lib/anthropic.rb` is one explicit `require_relative` list — there is no autoload, and users `require "anthropic"` themselves — so new files go there in dependency order (and a newly used stdlib into `manifest.yaml`; the Steepfile loads each entry as an RBS library, so a stdlib without RBS signatures also goes in its exclusion list or `steep check` fails). When a codegen sync conflicts in that file, keep every hand-written `require_relative` and take the generated side as it is — its removals as well as its additions — then check that `bundle exec ruby -e 'require "./lib/anthropic"'` still loads.
- The runtime tier (`lib/anthropic/internal/**`) stays provider-agnostic and dependency-free: the gem ships its own Net::HTTP transport, multipart writer and SSE decoder so it can stream in both directions without pinning an HTTP stack on applications. Runtime dependencies are the four range-pinned gems in the gemspec (exercised across versions by `dependency-versions.yml`); optional integrations (`aws-sdk-bedrockruntime`/`aws-sdk-core`, `googleauth`, `mcp`) are required lazily inside the helper that needs them, with an error naming the gem to add; and provider-specific decoding such as Bedrock's binary event-stream lives in `helpers/bedrock/`, applied from that client's `provider_middleware`.
- A lot of logic exists twice, GA and beta (`resources/messages.rb`/`resources/beta/messages.rb`, the `Models::X | Models::BetaX` arms in `MessageStream`, the GA and beta `resources/**/streaming_test.rb` suites), some entry points come in fours (`create`/`stream`/`stream_raw`/`count_tokens`), and the platform clients (`helpers/{bedrock,aws,vertex,google_cloud,foundry}/` plus `bedrock/mantle_client.rb`) each derive their own base URL and attach per-attempt auth, with Bedrock and Vertex also rewriting the request in `adapt_request`. A fix usually needs applying to every twin — a streaming-header fix once landed in the generated `stream_raw` and missed the hand-written `stream` beside it — and a shared piece (`Helpers::Messages`, `AWSAuth`) beats parallel copies.
- For anything cross-SDK (environment variable and option names, header semantics, credential precedence, the non-streaming `max_tokens`/timeout guard, telemetry values, helper shapes such as the accumulated stream returning the non-streaming `Message`), matching the other SDKs is the default; mention a deliberate divergence in the PR.

## Errors

- Everything the SDK raises on its own behalf derives from `Anthropic::Errors::Error` (`lib/anthropic/errors.rb`), so callers can rescue the family in one clause:
  - `APIStatusError` — the service answered with an error; carries `url`, `status`, `headers`, `body` and the parsed `type` (the body's `error.type`), and `APIStatusError.for` picks the concrete subclass by status (`BadRequestError`, `AuthenticationError`, `PermissionDeniedError`, `NotFoundError`, `ConflictError`, `UnprocessableEntityError`, `RateLimitError`, `InternalServerError`, otherwise plain `APIStatusError`). It is raised only once the retry policy is done (408/409/429/5xx, or whatever `x-should-retry` says, are retried first), and an `error` event inside an otherwise successful stream goes through the same factory off the already-open response, so `type` says more than `status` there.
  - `APIConnectionError`, with `APITimeoutError` beneath it — a transport failure with no status, which the client counts as retryable; it shares the `APIError` parent (`url`/`status`/`headers`/`body`) with `APIStatusError`.
  - `ConversionError` — a typed reader whose value didn't fit the model; the message points at `Model[:field]` for the raw value and `cause` carries the underlying error.
  - `RetryableError` — what middleware raises, or wraps anywhere in the `cause` chain, to opt a failure into the retry loop.
  - `ConfigurationError` for the credentials/config layer, and feature-specific subclasses next to their feature where a family of failures deserves its own type (`Credentials::WorkloadIdentityError`, `APIResponse::ConsumedBodyError`, the session accumulator's `AccumulationError`).
- Deliberately outside that family: bad arguments or option combinations at public entry points raise `ArgumentError`; a resource a platform client can't offer raises `NotImplementedError`; a missing optional gem raises a `RuntimeError`/`LoadError` naming the gem to install; and an exception from a tool inside the tool runner isn't an SDK failure — it becomes an `is_error: true` `tool_result` for the model.
- New code reuses these rather than adding types or raising bare `StandardError`/`RuntimeError` for SDK conditions, keeps the original exception as `cause`, and leaves HTTP-status mapping to `APIStatusError.for`.

## Common mistakes

- **Rewriting or second-guessing the request.** Don't validate, hoist, merge, reorder or drop parts of a request the caller built. Transform input only as far as the API spec specifies and pass the rest through verbatim (`extra_body`/`extra_headers`/`extra_query` exist so power users can always send what they need), letting the API return an actionable 400. (Protocol translation in `adapt_request` — `model` into the URL, `anthropic_version`/`anthropic_beta` into the body — is mapping, not rewriting.)
- **Inferring capabilities from model IDs.** Model-name lists go stale on the next launch and rarely cover the Bedrock/Vertex spellings; use an explicit option or just send the request. (The exact-match tables mirrored from the other SDKs — `Client::MODEL_NONSTREAMING_TOKENS` and `Resources::Messages::MODELS_TO_WARN_WITH_THINKING_ENABLED` — are the accepted precedents.)
- **Raising on data the SDK doesn't recognize.** Responses can carry enum values, block types and fields this version doesn't model, and the converters never raise on them: an unknown enum member comes through as the raw String, an unknown `type` inside a union of models is coerced best-effort into the nearest known variant class (whose `#type` is then that raw String, unknown fields still reachable through `#to_h`), and only wholly unmatched values stay Hashes — so a class match can receive unknown data, and code that cares checks `type` or the generated constants. Hand-written code should degrade the same way: handle what you recognize and pass the rest through — especially in `MessageStream`, the tool runner and middleware, where an exception tears down the caller's response — keeping fallback arms as no-ops unless the stream is genuinely malformed.
- **Losing wire data on the way back to the API.** When relaying API output into a new request, carry the model or a copy of its raw hash across (`to_h` is the model's live storage, so `dup` before changing it) rather than rebuilding from typed readers, which raise `ConversionError` for values that failed coercion (`model[:key]` still holds the raw value). Request bodies are symbol-keyed, so normalize a user hash's string keys once at the boundary (a stray `"model"` string key once duplicated the field on the wire); wire names come from `Converter.dump` (`format`, not `format_`); and `Time` goes out as RFC 3339 (`iso8601`), never `to_s`.
- **Sending `nil` where the key should be omitted.** `BaseModel#to_h` and request hashes keep a key if it was ever set, so an explicitly assigned `nil` serializes as `null`, which the API treats differently from an omitted key — build hashes without the keys you don't mean to send, and apply overrides delete-on-nil rather than with `Hash#merge`.
- **Streaming assumptions that don't hold** (each has bitten the accumulator at least once):
  - The accumulated message has to equal the non-streaming `Message`, GA and beta, so every field of `RawMessageDeltaEvent`/`MessageDeltaUsage` and their `Beta` twins gets folded, and both `resources/**/streaming_test.rb` suites test it.
  - Assigning `nil` through a generated setter poisons the field — even one declared `nil?: true` — so the next typed read raises; copy delta fields only when present.
  - An arm naming `Models::X` but not `Models::BetaX` silently no-ops on beta streams.
  - Not every block streams as text-style appends: some arrive complete at `content_block_start`, others as a placeholder plus one delta (compaction).
- **Clobbering headers.** `Util.normalized_headers` is last-wins by design (signed headers, a multipart `content-type` and a caller's `authorization` all rely on replacing), with `anthropic-beta` as the one comma-joined exception; beta flags arrive from the `betas:` param, generator-injected per-endpoint defaults and OAuth, and all of them have to survive (in hand-written code the generated `AnthropicBeta::*` constants age better than date literals). The helper-telemetry header is likewise a set — append and de-duplicate through the existing merge helper rather than overwriting it. Header names compare case-insensitively internally, but `Net::HTTP` re-canonicalizes their casing on the wire.
- **Transport slips.** SigV4 clients sign every attempt over the exact bytes sent (materialize enumerable/multipart bodies first; `encode_content` passes an already-encoded body through) — reusing a signature across retries has shipped twice as 403s. A body containing an `IO` makes the request non-retryable on purpose (`can_retry`), since pipes can't be rewound. Streaming requests send `accept-encoding: identity`, or every event arrives in one burst at the end. Leaving `Net::HTTP#read_body` early takes `throw`/`catch`, not `break`. Middleware runs per attempt inside the retry loop, receives an immutable `APIRequest` and an `APIResponse` for every status, and opts into retries with `Errors::RetryableError`.
- **Unverified claims about the API.** Check doc comments, error messages and PR text that say "the API rejects X" or "model Y requires Z" against the official Claude API docs, not a third-party page or a bug report.

## Style notes

- Type safety comes first. Downgrading a `# typed:` sigil, widening a signature to `T.anything`/`untyped`, or comparing enum values as bare strings is occasionally necessary but usually a sign to restructure — narrow by class, keep `@param`/`@return` and rbi/rbs types precise, and let the converters do coercion. `T.*` helpers are for `rbi/` only: the gem doesn't load `sorbet-runtime`, so `T.must`/`T.cast`/`T.let`/`T.unsafe` in `lib/`, `examples/` or `test/` type-check fine and then raise `NameError` when the code runs.
- Immutable things should actually be immutable: freeze constants and lookup tables, deep-freeze what you hand to user code (`Util.deep_frozen_copy`, as the middleware path does for `APIRequest`), `dup` caller-supplied arrays and hashes before storing them, and don't hand out references that let callers mutate state presented as fixed.
- Rubocop settles most formatting; the recurring manual points are double quotes unless the string contains them (`'{"a": 1}'` beats escapes, in YARD examples too), parentheses on calls with arguments inside methods and blocks, `alias_method`, bracketed symbol arrays, `_1`/`_2` block params, and fencing a deliberate `Type === value` with `rubocop:disable Style/CaseEquality` rather than letting autocorrect turn it into `is_a?`. Pattern matching is the house idiom in `lib/` and `test/`, which Sorbet doesn't read; typed examples use `case … when`.
- New siblings follow the existing shape: hash-or-model reads go through `Runner#read_field`, tool serialization and API names through `Helpers::Messages.distill_input_schema_models!`/`tool_api_name`, structured-output parsing through the `unwrap` step (`parse_input_schemas!`) that any new response path has to thread through, optional gems through the lazy `require` in the Vertex client. "How do we already do this elsewhere?" is usually the first review question, and new public surface (a `BaseTool` DSL keyword, a constructor option, an env-var name) is a maintainer call rather than something to slip into a fix.
- Comments and YARD in moderation: worth writing for the non-obvious (an invariant, a wire-format reason, the admission rule for a lookup table), not to restate what the code does or narrate its history — over-documenting the obvious is its own review finding. Param docs read "Defaults to `ENV["…"]`, otherwise …" and skip internal mechanics; product names in prose follow the public docs, while identifiers, env vars and error strings never change for a rebrand.
- Documentation stays out of `README.md`: don't add any there, or links to individual docs pages or to Markdown guides in this repository. The README covers installation, a first request and the requirements, and links to the docs site once. Documentation goes on [platform.claude.com/docs](https://platform.claude.com/docs).

## Tests

- A behaviour change comes with a test that fails before and passes after (worth saying so in the PR), covering the beta twin when the code is shared. Watch for vacuous cases — a lookup table was once mostly deleted under a "covering" test that stayed green because its inputs took a default path — and remember `assert_pattern { actual => ^expected }` compares while `actual => expected` merely binds.
- `test_helper.rb` turns on `parallelize_me!` and `prove_it!`, so every test asserts something and classes run in parallel unless they `extend Minitest::Serial` — which hand-written classes touching `ENV`, WebMock or other process state do, alongside `include WebMock::API` with `enable!`/`disable!` in `before_all`/`after_all` and `reset!` in `teardown`. Restore any `ENV` you change; the few `i_suck_and_my_tests_are_order_dependent!` classes are debt, not precedent.
- Retry paths don't really sleep in tests: `Kernel#sleep`/`Time.now` honour the `:mock_sleep`/`:time_now` thread variables, so set `Thread.current.thread_variable_set(:mock_sleep, [])` in `setup` when a test can retry.
- For request-shaping code, asserting on the exact wire request is what makes the test meaningful — WebMock's `assert_requested(…) { |req| … }` paired with a real `assert_*` (plain `webmock` is loaded, so `assert_requested` alone doesn't count towards `prove_it!`), or a capturing `request_options: {middleware: ->(req, nxt) { … }}`; for streaming, serve literal SSE bytes and check `accumulated_message`. Generated resource tests only check shapes against the mock, so behaviour tests for patches in `resources/*` go in hand-written files such as `test/anthropic/resources/messages/streaming_test.rb` and its `beta/` twin.

## Commits and pull requests

- Conventional Commits drive release-please and the changelog (`feat(scope):`, `fix(scope):`, `chore`, `docs`; `test` and `ci` are hidden). A `!` or `BREAKING CHANGE:` footer cuts a major version, which is rare and a maintainer call — describe the compatibility impact in the PR instead.
- One logical change per PR, against the current default branch, with formatting-only churn in its own commit.
- A good PR description says what was wrong (a short before/after helps), what changed, and what gives confidence — the failing-then-passing test plus any manual verification, and what the sibling SDKs do when the change is visible on the wire — and calls out behaviour changes and anything left unverified (no mock server, no cloud credentials) rather than implying it passed.
