# Migration guide

To upgrade to version 2 of the SDK, follow the [migration guide](https://platform.claude.com/docs/en/api/migration-2026-10-21#ruby) in the Claude API docs.
