# Anthropic SDK for Ruby

[![Gem Version](https://img.shields.io/gem/v/anthropic.svg)](https://rubygems.org/gems/anthropic)

The Anthropic SDK for Ruby provides access to the [Claude API](https://docs.anthropic.com/en/api/) from Ruby applications.

## Documentation

Full documentation is available at **[platform.claude.com/docs/en/api/sdks/ruby](https://platform.claude.com/docs/en/api/sdks/ruby)**.

## Installation

Add to your application's Gemfile:

<!-- x-release-please-start-version -->

```ruby
gem "anthropic", "~> 2.25.0"
```

<!-- x-release-please-end -->

## Getting started

```ruby
require "bundler/setup"
require "anthropic"

anthropic = Anthropic::Client.new(
  api_key: ENV["ANTHROPIC_API_KEY"] # This is the default and can be omitted
)

message = anthropic.messages.create(
  max_tokens: 1024,
  messages: [{role: "user", content: "Hello, Claude"}],
  model: Anthropic::Model::CLAUDE_OPUS_5_6
)

puts(message.content)
```


## Requirements

Ruby 3.2.0+

## Contributing

See [CONTRIBUTING.md](./CONTRIBUTING.md).

## License

This project is licensed under the Apache License, Version 2.0. See the [LICENSE](LICENSE) file for details. Versions released before the change from the MIT License, and third-party contributions merged before it, remain under the MIT License. See [LICENSE-MIT](LICENSE-MIT).

## Acknowledgements

Thank you [@alexrudall](https://github.com/alexrudall) for giving feedback, donating the anthropic Ruby Gem name, and paving the way by building the first Anthropic Ruby SDK.
