# Review instructions

## Report these as Important, as well as functional bugs

- A violation of this repository's `CLAUDE.md`. Quote the rule
- A new public name, parameter or option that the PR description does not list
- A new hand-written public name, parameter or option with a word in the wrong
  case, unless it overrides or implements an existing one, or is the same option
  on another client. In PascalCase and camelCase:
  - An initialism must be in capitals (`APIKey`, `UserID`), unless it starts a camelCase name
  - A product name that isn't an initialism must keep its capitals (`GitLab`)
- A behavior change that still applies with the PR's feature switched off
- A client-side copy of validation that the API does
- A new runtime check of an API response, including a model's tool input, or a
  new runtime type check of input the caller's types cover, even in a language
  that doesn't enforce them, where the code could go on without it. A clearer
  error for a value that would fail anyway isn't a reason, and neither is being
  more idiomatic or more robust. This rule doesn't cover a null check on an
  optional value, a value that decides a security or permission question, a tool
  runner parsing a model's tool input into the tool's declared type, or reading
  into an error body that may not be an object, where that read would otherwise
  throw, though the fields it reads still pass through as-is
- Code that validates, reorders, defaults or drops part of a request the caller
  built
- Code that fails on an enum member, union variant or field this version does
  not know
- A fix made to one copy of logic that exists more than once
- A behavior change with no test that fails before it and passes after
- A hand-written list of fields, variants or names that generated code also
  carries, where a missed member would cause a bug, with no tripwire test
- A comment that restates the code, or that runs past three lines on a symbol
  that is not public

## Don't report these

- A missing runtime check of an API response, a missing runtime type check of
  input the caller's types cover, or missing client-side validation. Don't
  suggest one as an idiom or for robustness. The exceptions are a value that
  decides a security or permission question, and reading into an error body that
  may not be an object, where that read would otherwise throw, though the fields
  it reads still pass through as-is
- What an application can do to its own process, credentials or telemetry

## This repository's own rules

The generator writes the rest of this file. Rules for reviewing this
repository's hand-written code go in this section, and a change anywhere else in
the file belongs in the generator.

### Report these as Important, as well as functional bugs

- A `case … in` on an event, content block or other API value with no `else` or
  catch-all arm that lets the value through, because an unmatched value raises
  `NoMatchingPatternError`
- Request rewriting, signing or response decoding for one platform that does not
  run from that client's `provider_middleware`
- A middleware, or a middleware API for users, built from separate request and
  response hooks. A middleware is an object with `#call(req, nxt)`

### Don't report these

- `String#downcase` on a header name as sensitive to the locale
- `Data.define` or `Struct.new` that `private_constant` or an `Internal`
  namespace hides from users
