# Message Helpers

## Streaming Responses

```ruby
stream = anthropic.messages.stream(
  max_tokens: 1024,
  messages: [{role: :user, content: "Say hello there!"}],
  model: :"claude-sonnet-5-6"
)

stream.text.each do |text|
  print(text)
end
puts
```

`client.messages.stream` returns a `MessageStream` which is an `Enumerable` that emits events and accumulates messages.

The HTTP stream will be cancelled when the MessageStream's events are exhausted, or if you call break while consuming the stream. You can also close it prematurely by calling `stream.close`.

See examples of streaming helpers in action in:

- [`examples/messages_stream.rb`](examples/messages_stream.rb) - Basic streaming
- [`examples/messages_stream_advanced.rb`](examples/messages_stream_advanced.rb) - Advanced streaming patterns
- [`examples/thinking_stream.rb`](examples/thinking_stream.rb) - Thinking events streaming
- [`examples/tools_stream.rb`](examples/tools_stream.rb) - Tool use streaming
- [`examples/citations_stream.rb`](examples/citations_stream.rb) - Document citations streaming
- [`examples/text_stream.rb`](examples/text_stream.rb) - Text streaming
- [`examples/web_search_stream.rb`](examples/web_search_stream.rb) - Web search streaming

### Methods

#### `.text`

Iterate over just the text deltas in the stream:

```ruby
stream.text.each do |text|
  print(text)
end
puts
```

#### `.close`

Aborts the request.

#### `.until_done`

Blocks until the stream has been read to completion.

#### `.accumulated_message`

Blocks until the stream has been read to completion and returns the accumulated `Message` object.

#### `.accumulated_text`

Blocks until the stream has been read to completion and returns all `text` content blocks concatenated together.

#### `.headers`

Returns the HTTP response headers from the streaming request. Provides access to rate limit information, request IDs, and other metadata.

#### `.request_id` / `.workspace_id`

Returns the `request-id` / `anthropic-workspace-id` response header from the streaming request, or `nil` if absent.

#### `.status`

Returns the HTTP status code from the streaming request.

### Events

The events listed here are just the event types that the SDK extends, for a full list of the events returned by the API, see [these docs](https://platform.claude.com/docs/en/api/messages-streaming#event-types).

```ruby
require "anthropic"

stream = anthropic.messages.stream(
  max_tokens: 1024,
  messages: [{role: :user, content: "Say hello there!"}],
  model: :"claude-sonnet-5-6"
)

stream.each do |event|
  case event
  when Anthropic::Streaming::TextEvent
    print(event.text)
  when Anthropic::Streaming::ContentBlockStopEvent
    print("\n\ncontent block finished accumulating #{event.content_block}")
  end
end

puts

# you can still get the final accumulated message outside of
# the context manager, as long as the entire stream was consumed
# inside of the context manager
accumulated = stream.accumulated_message
puts("accumulated message: #{accumulated.to_json}")
```

#### `TextEvent`

This event is yielded whenever a text `content_block_delta` event is returned by the API & includes the delta and the accumulated snapshot, e.g.

```ruby
when Anthropic::Streaming::TextEvent
  event.text  # " there"
  event.snapshot  # "Hello, there"
```

#### `InputJsonEvent`

This event is yielded whenever a JSON `content_block_delta` event is returned by the API & includes the delta and the accumulated snapshot, e.g.

```ruby
when Anthropic::Streaming::InputJsonEvent
    event.partial_json  # ' there"'
    event.snapshot  # '{"message": "Hello, there"'
```

#### `MessageStopEvent`

The event is yielded when a full Message object has been accumulated.

```ruby
when Anthropic::Streaming::MessageStopEvent
    event.message  # Message
```

#### `ContentBlockStopEvent`

The event is yielded when a full ContentBlock object has been accumulated.

```ruby
when Anthropic::Streaming::ContentBlockStopEvent
    event.content_block  # ContentBlock
```

With `resumption` enabled and the `resumption-2026-10-08` beta, a response can stop in the middle of a block. In `client.beta.messages.stream`:

- `event.incomplete` is `true` for the block that was cut off, and `event.content_block` is an `incomplete_*` block, such as `incomplete_tool_use`. `stream.accumulated_message` has it in `incomplete_content`, not `content`.
- When you resume the turn, the response repeats the output of that block. Events for the repeated output have `replayed` set to `true`, and `stream.text` skips them.

#### `MessageStopEvent`

The event is yielded when a full Message object has been accumulated.

```ruby
when Anthropic::Streaming::MessageStopEvent
    event.message  # Message
```

#### `CitationEvent`

```ruby
when Anthropic::Streaming::ContentBlockStopEvent
    event.citation # Citation
    event.snapshot # Array[Citation] including all of the accumulated citations so far
```

#### `ThinkingEvent`

```ruby
when Anthropic::Streaming::ThinkingEvent
    event.thinking # String
    event.snapshot # The accumulated thinking so far
```

#### `SignatureEvent`

```ruby
when Anthropic::Streaming::SignatureEvent
    event.signature # Signature from a signature_delta event
```

# Input Schema Helpers

Input schemas define structured data classes for tools and structured outputs using `Anthropic::BaseModel`.

## Basic Usage

```ruby
class GetWeatherInput < Anthropic::BaseModel
  required :location, String, doc: "The city and state, e.g. San Francisco, CA"
  optional :unit, Anthropic::EnumOf[:celsius, :fahrenheit], doc: "Temperature unit"
end

class GetWeather < Anthropic::BaseTool
  doc "Get the current weather in a given location"
  input_schema GetWeatherInput

  def call(input) = ...
end
```

## Field Types

- `required :name, Type` - Required field
- `optional :name, Type, doc: "description"` - Optional field
- `required :name, Type, doc: "description", nil?: true` - Required but nullable

## Supported Types

### Basic Types

**`String`** - Text values with optional validation:

```ruby
required :name, String, doc: "User's full name"
required :code, String, min_length: 3, doc: "Airport code (e.g., JFK)"
```

**`Integer`** - Whole numbers:

```ruby
required :age, Integer, doc: "Age in years"
optional :max_stops, Integer, nil?: true
```

**`Float`** - Decimal numbers:

```ruby
required :price, Float, doc: "Price in USD"
required :latitude, Float, doc: "GPS latitude"
```

**`Anthropic::Boolean`** - true/false values:

```ruby
optional :flexible_dates, Anthropic::Boolean
optional :nonstop_only, Anthropic::Boolean, nil?: true
```

### Complex Types

**`Anthropic::EnumOf[:option1, :option2]`** - Limited set of values:

```ruby
required :cabin, Anthropic::EnumOf[:economy, :premium, :business, :first]
required :unit, Anthropic::EnumOf[:celsius, :fahrenheit], nil?: true
```

**`Anthropic::ArrayOf[Type]`** - Arrays of any supported type:

```ruby
required :passengers, Anthropic::ArrayOf[Passenger, nil?: true]
optional :preferred_airlines, Anthropic::ArrayOf[String], nil?: true
required :coordinates, Anthropic::ArrayOf[Float]
```

**`Anthropic::UnionOf[Type1, Type2]`** - Multiple possible types:

```ruby
required :origin, Anthropic::UnionOf[String, Airport]  # Either "JFK" or Airport object
required :value, Anthropic::UnionOf[Integer, String]   # Either 42 or "42"
```

**Nested Models** - Other `Anthropic::BaseModel` subclasses:

```ruby
class Airport < Anthropic::BaseModel
  required :code, String
  required :name, String
end

class FlightSearch < Anthropic::BaseModel
  required :origin, Airport           # Nested object
  optional :alternate, Airport, nil?: true
end
```

### Nullable Fields with `nil?: true`

Add `nil?: true` to make any field accept `nil` values:

```ruby
class Passenger < Anthropic::BaseModel
  required :name, String                                          # Cannot be nil
  required :seat, Anthropic::EnumOf[:window, :aisle], nil?: true  # Can be nil
  optional :bags, Integer, nil?: true                             # Optional AND nullable
end
```

This works with `ArrayOf[...]` as well as `HashOf[...]`

```ruby
Anthropic::ArrayOf[String, nil?: true]
```

You can also use `Anthropic::UnionOf[..., NilClass]` to construct an arbitrary nilable type

```ruby
Anthropic::UnionOf[String, NilClass]
```

**Usage patterns:**

- `required :field, Type` - Must be provided, cannot be nil
- `required :field, Type, nil?: true` - Must be provided, but can be nil
- `optional :field, Type` - May be omitted, cannot be nil if provided
- `optional :field, Type, nil?: true` - May be omitted or be nil

# Tool Use Helpers

Tools let Claude call external functions. There are three approaches:

## 1. Manual Tool Handling

Handle tool calls yourself:

```ruby
message = client.messages.create(
  model: "claude-sonnet-5-6",
  max_tokens: 1024,
  messages: [user_message],
  tools: [GetWeather.new]
)

if message.stop_reason == :tool_use
  tool = message.content.grep(Anthropic::Models::ToolUseBlock).first
  # Execute your tool logic here
  # Then send tool_result back to continue conversation
end
```

## 2. Streaming Tools

Get tool input as it streams:

```ruby
stream = client.messages.stream(
  model: "claude-sonnet-5-6",
  max_tokens: 1024,
  tools: [GetWeather.new],
  messages: [...]
)

stream.each do |event|
  case event
  in Anthropic::Streaming::InputJsonEvent
    puts(event.partial_json) # Incremental JSON
    puts(event.snapshot)     # Full JSON so far
  else
  end
end

# Get parsed tool calls
tool_uses = stream.accumulated_message.content.grep(Anthropic::ToolUseBlock)
```

## 3. Auto-Looping Tool Runner (Beta)

Automatically execute tools and continue conversation:

```ruby
class CalculatorInput < Anthropic::BaseModel
  required :lhs, Float
  required :rhs, Float
  required :operator, Anthropic::InputSchema::EnumOf[:+, :-, :*, :/]
end

class Calculator < Anthropic::BaseTool
  doc "i am a calculator and i am good at math"

  # you must specify the input schema to the tool
  input_schema CalculatorInput

  # you can override `#parse` to pre-process the tool call arguments prior to `#call`
  def parse(value) = value

  def call(expr)
    expr.lhs.public_send(expr.operator, expr.rhs)
  end
end

tool = Calculator.new

# Automatically handles tool execution loop
client.beta.messages.tool_runner(
  model: "claude-sonnet-5-6",
  max_tokens: 1024,
  messages: [{role: "user", content: "What's 15 * 7?"}],
  tools: [tool]
).each_message { puts _1.content }
```

### Message Threads in the Tool Runner

The tool runner keeps its conversation in a [message thread](#message-threads-beta) by default. Pass `thread: false` to send the whole history with every request. `system_` and `tools` cannot change during a run unless you pass `thread: false`.

### Tool Runner Methods

#### `#each_message` - Process Messages as They Complete

Process each message after Claude responds. Good for filtering content or triggering actions:

```ruby
runner.each_message do |message|
  text_blocks = message.content.grep(Anthropic::Models::Beta::BetaTextBlock)
  puts "Claude says: #{text_blocks.first&.text}" unless text_blocks.empty?
end
```

#### `#each_streaming` - Get Real-time Streaming Updates

See text and tool calls as they happen in real-time:

```ruby
runner.each_streaming do |stream|
  stream.each { |event| print(event.text) if event.respond_to?(:text) }
  puts "\nFinal: #{stream.accumulated_text}"
end
```

#### `#next_message` - Manual Step-by-Step Control

Get one message at a time for fine-grained control:

```ruby
loop do
  message = runner.next_message
  break if message.nil?
  # Process message and decide whether to continue
end
```

#### `#feed_messages` - Inject Messages Mid-Conversation

Add your own messages to guide the conversation:

```ruby
runner.each_message do |message|
  if message.content.grep(Anthropic::Models::Beta::BetaTextBlock).any? { |block| block.text.include?("let me") }
    runner.feed_messages({role: :user, content: "Say 'allow me' instead"}, ...)
  end
end
```

#### `#params` - Inject Messages Mid-Conversation

Get the current parameter of the runner. You can inspect `#params` to see what was the previous request parameter that resulted in the current response.

`runner.params[:messages]` holds the conversation so far, tool calls and results included. The runner copies the `messages` array you create it with or assign with `runner.params = …`, so your own array stays as it was.

And by modifying `#params`, you can customize the next request parameters as well.

```ruby
runner.each_message do |message|
  puts runner.params

  runner.params.update(max_tokens: 9999)
end
```

#### `#add_tools` / `#remove_tools` - Add and Remove Tools Mid-Conversation

Changing `tools:` in the middle of a conversation misses the prompt cache for everything sent so far. With the `inline-tools-2026-09-15` beta a tool change is sent as a message instead, and `#add_tools` and `#remove_tools` do that for you. `tools:` stays exactly as you first passed it.

```ruby
runner = client.beta.messages.tool_runner(
  model: "claude-sonnet-5-6",
  max_tokens: 1024,
  betas: ["inline-tools-2026-09-15"],
  messages: [{role: "user", content: "Find a slot for a 30 minute call with Sam next week."}],
  tools: [GetTime.new]
)

find_free_slots = FindFreeSlots.new
runner.each_message do |message|
  runner.add_tools(find_free_slots) if calendar.just_connected?
  runner.remove_tools(find_free_slots) if calendar.just_disconnected? # or by name: "find_free_slots"
end
```

`#add_tools` takes one or more of what `tools:` holds, and sends the whole definition either way.

- An `Anthropic::BaseTool` can be called from the request that carries its definition, and replaces a tool of the same name straight away: a call the model has already made in the message you're handling runs the new one.
- A raw definition is sent as given and never run by the tool runner. That covers server tools such as `{type: "web_search_20250305", name: "web_search"}` and client tools with nothing to run behind them (a call to one gets the "not found" error result). It also stops a tool of the same name from running.
- An `mcp_toolset` definition also needs its server in `mcp_servers:`, which `#add_tools` doesn't change.

`#remove_tools` takes one or more tools, or their names. A removed tool stops being run straight away, so a call the model has already made to it in the message you're handling gets the "not found" error result. It stays removed until you pass it to `#add_tools` again. Removing a server tool only tells the model.

A few things to know:

- Changes made while you're handling a message go out together as one `role: :system` message right after that turn's tool results, in the order you made them. Changes made before the first request follow the initial messages.
- After a paused turn (`pause_turn`) the turn is sent back as it came, and the changes go out with the request after that.
- Changes still waiting when the run ends are never sent, also when `#compact_before_next_turn` compacts after that last turn.
- A change made on the same turn as `#compact_before_next_turn` goes out with the compaction request, and the tools you added or removed stay that way for the tool runner after the compaction.
- In the rare case where a compaction response comes back without `tool_changes` even though the summarized messages added or removed tools, the model goes back to the tools in `tools:` and the tool runner does not detect it. Call `#add_tools` / `#remove_tools` again after that compaction if you need the change restored.
- The runner doesn't add the beta for you, so pass `betas: ["inline-tools-2026-09-15"]`.
- Changing `tools:` through `#params` still works with `thread: false`, but misses the prompt cache. On a [message thread](#message-threads-in-the-tool-runner) the runner raises `Anthropic::Errors::Error`.
- Use either these methods or `tool_addition` / `tool_removal` blocks you append yourself for a given tool, not both.

#### `#run_until_finished` - Complete and Get All Messages

Let the conversation finish, then process all messages at once:

```ruby
first_msg = runner.next_message
runner.feed_messages({role: :user, content: "Be more confident"}) if needed
all_messages = runner.run_until_finished
```

#### `#compact_before_next_turn` - Compact the Conversation

With the `compact-2026-09-04` beta you decide when a conversation is compacted: a request with the `compaction` param returns a single `compaction` block, which then replaces the messages it summarizes. In a tool runner, call `#compact_before_next_turn` and the runner does this for you:

```ruby
runner = client.beta.messages.tool_runner(
  model: "claude-sonnet-5-6",
  max_tokens: 1024,
  betas: ["compact-2026-09-04"],
  messages: [{role: "user", content: "Find every page that mentions rate limits."}],
  tools: [search_docs]
)

runner.each_message do |message|
  runner.compact_before_next_turn if message.usage.input_tokens > 100_000
end
```

The call only schedules the compaction. Once the current turn has finished, including any tool calls, the runner requests a summary, replaces its messages with the compaction response the API returns, and carries on. A turn that was paused (`pause_turn`) is resumed and finished first. If the current turn is the last one, the runner compacts and then stops. If you call it before the first request, the compaction is the first request, unless a turn is paused.

You get the compaction response like any other message (`#each_message` and `#each_streaming` yield it, `#next_message` returns it), and it doesn't count towards `max_iterations`. It has `stop_reason: :compaction`, the summary is in `message.content.first.content`, and its top-level `usage.input_tokens` and `usage.output_tokens` are 0: what the compaction cost is in `usage.iterations`. Calling `#compact_before_next_turn` while handling that message does nothing, so a threshold like the one above doesn't compact twice.

`#compact_before_next_turn` takes the same config as the `compaction:` param of `messages.create`, for example to give your own summarization instructions:

```ruby
runner.compact_before_next_turn({type: :summarize, instructions: "Keep the page URLs found so far."})
```

A few things to know:

- Calling it again before the compaction runs replaces the pending one.
- The runner doesn't add the beta for you, so pass `betas: ["compact-2026-09-04"]`.
- `context_management`, `stop_sequences`, a `tool_choice` that forces a tool (`any` or `tool`) and the output format (`output_config[:format]`, also in each entry of `fallbacks`, or the deprecated `output_format`) are left out of the compaction request, because the API doesn't accept them together with `compaction`, and are sent again afterwards. `#compact_before_next_turn` raises an `ArgumentError` if `context_management` has a `compact_*` edit, and so does adding one while a compaction is pending.
- While you're handling the compaction response in an `#each_message` or `#each_streaming` block, `#feed_messages` and assigning `runner.params = …` with different `messages` raise an `ArgumentError`, because the compaction response is about to replace the messages. Other params can still be changed. To change the messages in a way the runner notices during a run, assign `runner.params = …` or use `#feed_messages`; editing the array in place is not detected while a compaction is in progress.
- If the API returns no summary, the runner prints a warning and keeps the messages as they are.
- If the run ends on a turn that was cut short with tool calls that never ran (`stop_reason: :max_tokens`, for example), the pending compaction is skipped with a warning. With the resumption beta, the same goes for a turn whose last complete block is thinking or a server tool's call or result, unless you appended a message to the thread after it. It is also skipped if the run stops at `max_iterations` or you `break` out of the block.
- `#next_message` only returns the last message once the run has finished. Call `#compact_before_next_turn` and then `#next_message` once more to compact after it.
- The `compaction` param itself can't be set on a tool runner, because every request in the loop would compact again.

## Tool Definition Options

`doc` and `input_schema` declare a tool's `description` and `input_schema`, and its `name` is derived from the class name. Every other property of the [tool definition](https://platform.claude.com/docs/en/agents-and-tools/tool-use/implement-tool-use) — such as `strict`, `cache_control`, `defer_loading`, `allowed_callers`, `eager_input_streaming` or `input_examples` — is declared with `tool_options`. The options are sent whenever the tool is passed in `tools:`, whether to `create`, `stream` or the tool runner:

```ruby
class Calculator < Anthropic::BaseTool
  doc "i am a calculator and i am good at math"
  input_schema CalculatorInput

  # guarantee schema-conformant tool calls, and put a prompt-caching breakpoint after this tool
  tool_options strict: true, cache_control: {type: :ephemeral}

  def call(expr)
    expr.lhs.public_send(expr.operator, expr.rhs)
  end
end
```

Options accumulate — calling `tool_options` again merges into what was already declared, and a subclass starts from its superclass's options — so shared settings can live on a common base class:

```ruby
class StrictTool < Anthropic::BaseTool
  tool_options strict: true
end

class Calculator < StrictTool
  doc "i am a calculator and i am good at math"
  input_schema CalculatorInput
  tool_options cache_control: {type: :ephemeral} # sent with strict: true as well
  # ...
end
```

See [strict tool use](https://platform.claude.com/docs/en/agents-and-tools/tool-use/strict-tool-use) for what `strict: true` guarantees and the schema features it supports.

## Tools Added Mid-Conversation

With the `inline-tools-2026-09-15` beta, a `tool_addition` block in a `role: :system` message can define a tool by value. Its `definition` takes the same forms as an entry of `tools:`: it is sent as the same tool definition, and the tool's `tool_use` blocks get `parsed` the same way:

```ruby
message = client.beta.messages.create(
  model: "claude-sonnet-5-6",
  max_tokens: 1024,
  betas: ["inline-tools-2026-09-15"],
  tools: [GetWeather.new],
  messages: [
    {role: :user, content: "What's 15 * 7?"},
    {role: :system, content: [{type: :tool_addition, tool: {type: :tool_definition, definition: Calculator.new}}]}
  ]
)
```

The tool runner does not call a tool defined this way; it only calls the tools passed in `tools:`.

## Examples

See example files: `examples/tools*.rb` and `examples/auto_looping*.rb`

# Message Threads (Beta)

A message thread keeps the conversation on the server, so each request sends only the new messages instead of the whole history. `client.beta.messages.thread` takes what `client.beta.messages.create` takes and sends nothing until the first turn.

```ruby
thread = client.beta.messages.thread(
  model: "claude-sonnet-5-6",
  max_tokens: 1024,
  system_: "You are a concise travel guide."
)

reply = thread.send_message({role: :user, content: "Name one thing to see in Lisbon."})
puts reply.content.grep(Anthropic::Models::Beta::BetaTextBlock).first&.text

# Sends this message alone, and continues from the first reply
reply = thread.send_message({role: :user, content: "How do I get there from the airport?"})
```

`thread.tool_runner` runs the tool loop over this thread.

With `resumption` enabled and the `resumption-2026-10-08` beta, a reply can stop before it is complete. To resume it, call `send_message` with no messages. If a runner from `thread.tool_runner` stopped there, call `thread.tool_runner` again instead, and repeat any `add_tools` and `remove_tools` on the new runner.

Objects you pass aren't copied and edits to them can reach later requests, including automatic resumes, so give each user their own thread and objects.

If you use a tool runner or might resume by hand, set credentials and MCP servers when you create the thread or runner, not per call. A resume reuses the params and `extra_headers` of the call that stopped, credentials included, for that request only. Pass per-call values again after any failed call or broken stream, or when you pass a token or disable resumption.

Replace each param separately, and `extra_headers` as a whole: pass it to the call that resumes, or set it with `thread.update` (before `thread.tool_runner`, if a runner resumes). Giving `runner.params` the value it already has doesn't replace it. A resume doesn't reuse `fallback_credit_token` or other `request_options`. The API can reject a resume that changes request fields, including which user profile, workspace and MCP servers it uses.

A tool runner that resumes a turn also runs the turn's earlier tool calls, which are not in the message it yields, even ones an earlier runner stopped at with `break`. To choose which calls run, finish the turn with `send_message` instead, then answer its calls in `thread.messages` yourself.

If `send_message` or `stream` fails and `thread.messages` is longer than before the call, the thread kept your message. Call `send_message` with no messages to try again, because sending the message again would repeat it. Otherwise, make the same call again. A call that resumes an earlier call's reply returns only the rest of the turn. The earlier content, including any tool calls to answer, is in `thread.messages`.

After an automatic resume fails or you leave its stream, trying again starts the call over, so output is billed again and tools can run again. The thread keeps that call's container, and its `system_` and `tools` if it created the thread. Pass its other params again, or the thread's own are used. If the call started that container, use `thread.update` before you try again to set `container` to `nil`, or to just its `skills` if it has any.

Keep files open and unchanged for a retry. With resumption on, the thread rewinds them. With it off, rewind them yourself, or they are sent empty. Pipes can't be rewound, so read them into a string first.

## Examples

- [`examples/message_threads.rb`](examples/message_threads.rb) - Message threads

# Resuming a Turn Automatically (Beta)

`BetaAutoResumeMiddleware` finishes turns that stop early, so that one call returns the whole turn. When a response stops at `max_tokens`, the server timeout or `pause_turn`, the middleware sends another request that continues where the response stopped.

```ruby
client = Anthropic::Client.new(middleware: [Anthropic::BetaAutoResumeMiddleware.new(max_resumes: 3)])
```

- `max_resumes` is the most times to resume one turn. `should_resume` is called each time to decide. Pass one or both. A turn that reaches the limit is returned as it is.
- To use other limits for one call, add another instance with `request_options: {middleware: [...]}`. The last one added applies.
- To turn it off for one call, pass `resumption: {type: :disabled}`.
- `max_tokens` and `timeout` apply to each request, not to the whole turn. A request that reaches `timeout` (10 minutes by default, unless it is a stream that has started) is not resumed, so raise it for long turns.
- `usage` is the total of the turn. If more than one model served the turn, `usage` covers only the last one, and `usage.iterations` covers them all.
- If a request that resumes the turn fails, the call raises its error.
- The API does not resume every request, for example one with a small `max_tokens`.
- If a block was cut off and the turn was not resumed, the block is in `incomplete_content`, not `content`.
- `parsed_output` only reads `content`, so it is `nil` for an answer that is still cut off, unless a complete text block comes just before it.
- A [message thread](#message-threads-beta) resumes its turns within the same limits.
- Add it to `middleware` directly. If you wrap it in another middleware, threads do not resume and tool runners ignore its limits.
- It does not apply to requests that set `thread` themselves, to `count_tokens` or to batches. If one of these needs the `resumption-2026-10-08` beta, pass it in `betas`.
- It cannot be combined with `BetaRefusalFallbackMiddleware`. To handle refusals, use the `fallbacks` request param, where it is available. Fallbacks are not tried once a turn resumes. With auto-resume on, a fallback model starts the text again instead of continuing it, so text before a `fallback` block can be repeated after it. To avoid showing it twice, clear the reply's displayed text since the last tool result when that block arrives, and send the history back unchanged. `stream.text` does not include the block, so read the stream's events instead.

## Examples

- [`examples/auto_resume.rb`](examples/auto_resume.rb) - Resuming a turn automatically

# Structured Outputs

Structured outputs allow you to constrain Claude's responses to follow a specific JSON schema, making it easier to extract structured data. Use the `output_config` parameter with a `BaseModel` class to define the expected output format.

## Basic Usage

```ruby
class FamousNumber < Anthropic::BaseModel
  required :value, Float
  optional :reason, String, doc: "why is this number mathematically significant?"
end

class Output < Anthropic::BaseModel
  doc "some famous numbers"

  required :numbers, Anthropic::ArrayOf[FamousNumber], min_length: 3, max_length: 5
end

message = anthropic.messages.create(
  model: "claude-sonnet-5-6",
  max_tokens: 1024,
  messages: [{role: "user", content: "give me some famous numbers"}],
  output_config: {format: Output}
)

# Access the parsed output directly
message.parsed_output
# => #<Output numbers=[#<FamousNumber value=3.14159... reason="Pi is the ratio...">...]>
```

The `output_config` parameter accepts:
- `{format: MyModel}` - Pass a `BaseModel` class directly
- `{format: {type: :json_schema, schema: {...}}}` - Pass a raw JSON schema

## Accessing Parsed Output

When using `output_config`, the response is automatically parsed and validated against your model:

### Using `#parsed_output`

The `Message` object provides a convenience method:

```ruby
message.parsed_output  # Returns the parsed model instance or nil
```

### Using `TextBlock#parsed`

You can also access the parsed content directly from the text block:

```ruby
text_block = message.content.grep(Anthropic::Models::TextBlock).last
text_block.parsed  # Returns the parsed model instance
```

If parsing fails, `parsed` will contain `{error: "error message"}`.

## Streaming Structured Outputs

Structured outputs work with streaming. The parsed output is available after the stream completes:

```ruby
stream = anthropic.messages.stream(
  model: "claude-sonnet-5-6",
  max_tokens: 1024,
  messages: [{role: "user", content: "give me some famous numbers"}],
  output_config: {format: Output}
)

# Stream the raw text as it arrives
stream.text.each { |text| print(text) }

# Get the parsed output from the accumulated message
stream.accumulated_message.parsed_output
# => #<Output numbers=[...]>
```

## Token Counting

The `count_tokens` method also supports `output_config`:

```ruby
result = anthropic.messages.count_tokens(
  model: "claude-sonnet-5-6",
  messages: [{role: "user", content: "give me some famous numbers"}],
  output_config: {format: Output}
)
```

## Examples

See example files:
- [`examples/structured_output.rb`](examples/structured_output.rb) - Basic structured output
- [`examples/structured_output_stream.rb`](examples/structured_output_stream.rb) - Streaming structured output

# Microsoft Foundry

`Anthropic::FoundryClient` talks to [Claude in Microsoft Foundry](https://platform.claude.com/docs/en/build-with-claude/claude-in-microsoft-foundry). It has the same interface as `Anthropic::Client`, except for the Models and Message Batches APIs, which Foundry does not serve.

```ruby
anthropic = Anthropic::FoundryClient.new(
  resource: "example-resource", # defaults to ENV["ANTHROPIC_FOUNDRY_RESOURCE"]
  api_key: "my-foundry-api-key" # defaults to ENV["ANTHROPIC_FOUNDRY_API_KEY"]
)

message = anthropic.messages.create(
  model: "claude-sonnet-5-6", # the name of your deployment
  max_tokens: 1024,
  messages: [{role: "user", content: "Hello, Claude"}]
)
```

Requests go to `https://{resource}.services.ai.azure.com/anthropic/`. To use another endpoint, pass `base_url` (or set `ANTHROPIC_FOUNDRY_BASE_URL`) instead of `resource`.

Foundry requires a `Content-Length`, so a file or skill upload is held in memory while it is sent rather than streamed.

## Microsoft Entra ID

Instead of an API key, pass `azure_ad_token_provider`: a callable that returns an access token for the `Anthropic::FoundryClient::ENTRA_ID_SCOPE` scope. It is called on every attempt, including retries, so it should cache the token until it is close to expiry.

```ruby
anthropic = Anthropic::FoundryClient.new(
  resource: "example-resource",
  azure_ad_token_provider: -> { fetch_entra_id_token(scope: Anthropic::FoundryClient::ENTRA_ID_SCOPE) }
)
```

## Examples

See example files:
- [`examples/foundry.rb`](examples/foundry.rb) - Basic usage with an API key
